# AI Contribution Policy
Source: https://modelcontextprotocol.io/community/ai-policy

How AI assistance must be disclosed in contributions to the MCP project, and which uses of AI are not allowed.

> [!WARNING]
>
> If you are using **any kind of AI assistance** to contribute to Model Context
> Protocol, it must be disclosed.

We welcome and encourage the use of AI tools to help improve Model Context Protocol. Many valuable contributions have been enhanced with AI assistance for code generation, bug fixes, and feature evolution.

That being said, if you are using any kind of AI assistance (e.g., agents such as Claude Code, Codex) while contributing to Model Context Protocol, **this must be disclosed**, along with the extent to which AI assistance was used (e.g., documentation comments vs. code generation).

Trivial changes, like spacing or typo fixes, do not need disclosure.

An example disclosure:

> This PR was written primarily by Claude Code.

Or a more detailed disclosure:

> I consulted ChatGPT to understand the codebase but the solution was fully authored manually by myself.

Failing to disclose AI assistance is disrespectful of the time of the people who review your contribution, and it makes it difficult to determine how much scrutiny to apply to it.

## What we're looking for

When submitting AI-assisted contributions, please ensure they include:

* **Clear disclosure of AI use** - You are transparent about AI use and the degree to which you're using it for the contribution
* **Human understanding** - You personally understand what the changes do
* **Clear rationale** - You can explain why the change is needed and how it fits within Model Context Protocol goals
* **Concrete evidence** - Where applicable, include test cases, scenarios, or examples that demonstrate the improvement
* **Your own analysis** - Tell us in your own words what you tested and what you are unsure about

## What we'll act on

We reserve the right to close submissions that appear not to follow the disclosure policy, or whose author does not clearly understand the changes they are proposing.

The following are prohibited, whether or not AI use is disclosed. They can result in a ban from the `modelcontextprotocol` organization and its community spaces, up to and including a permanent action:

* **Opening overly-verbose (not human-edited) AI-generated issues.** We treat them as spam.
* **Posting AI-generated messages in our contributor Discord server.** We have some of the most productive human-to-human discussions in this space and have zero-tolerance for AI-generated messages here.
* **Posting AI-generated comments or replies in public issues, pull requests, or discussions.** We're looking at getting good, high-signal feedback, not someone pointing their agent at a PR and asking for a response.
* **Posting AI-generated multimedia, including but not limited to images, audio, and videos.** This is simply not the right place for it.

This prohibition is about *taking part in conversations* - we all benefit from engaging with and learning from humans where it matters most,
and we do not want AI use in direct human-to-human communication.

[Maintainers and trusted collaborators](/community/contributor-ladder) may make use of AI in contributing to MCP projects, as they have been vetted to both deeply understand the project and have domain expertise to steer AI agents in the right direction. The same disclosure policy applies to them.

Drive-by AI-generated comments will be deleted, and the people who post them banned.

## Scope

This policy applies to all repositories in the [modelcontextprotocol](https://github.com/modelcontextprotocol) organization, including the specification, SDKs, reference servers, and tooling.