# Antitrust Policy
Source: https://modelcontextprotocol.io/community/antitrust

MCP Project Antitrust Policy for participants and contributors

**Effective: September 29, 2025**

This policy applies to MCP meetings, working groups, interest groups, and any other project forum where competitors may be present. See [Meetings and channels](/community/working-interest-groups#meetings-and-channels) for how group meetings are run.

## Introduction

The goal of the Model Context Protocol open source project (the "Project") is to develop a universal standard for model-to-world interactions, including enabling LLMs and agents to seamlessly connect with and utilize external data sources and tools. The purpose of this Antitrust Policy (the "Policy") is to avoid antitrust risks in carrying out this pro-competitive mission.

Participants in and contributors to the Project (collectively, "participants") will use their best reasonable efforts to comply in all respects with all applicable state and federal antitrust and trade regulation laws, and applicable antitrust/competition laws of other countries (collectively, the "Antitrust Laws").

The goal of Antitrust Laws is to encourage vigorous competition. Nothing in this Policy prohibits or limits the ability of participants to make, sell or use any product, or otherwise to compete in the marketplace. This Policy provides general guidance on compliance with Antitrust Law. Participants should contact their respective legal counsel to address specific questions.

This Policy is conservative and is intended to promote compliance with the Antitrust Laws, not to create duties or obligations beyond what the Antitrust Laws actually require. In the event of any inconsistency between this Policy and the Antitrust Laws, the Antitrust Laws preempt and control.

## Participation

Technical participation in the Project shall be open to all, subject only to compliance with the provisions of the Project's charter and other governance documents.

## Conduct of Meetings

At meetings among actual or potential competitors, there is a risk that participants in those meetings may improperly disclose or discuss information in violation of the Antitrust Laws or otherwise act in an anti-competitive manner. To avoid this risk, participants must adhere to the following policies when participating in Project-related or sponsored meetings, conference calls, or other forums (collectively, "Project Meetings").

Participants must not, in fact or appearance, discuss or exchange information regarding:

* An individual company's current or projected prices, price changes, price differentials, markups, discounts, allowances, terms and conditions of sale, including credit terms, etc., or data that bear on prices, including profits, margins or cost.
* Industry-wide pricing policies, price levels, price changes, differentials, or the like.
* Actual or projected changes in industry production, capacity or inventories.
* Matters relating to bids or intentions to bid for particular products, procedures for responding to bid invitations or specific contractual arrangements.
* Plans of individual companies concerning the design, characteristics, production, distribution, marketing or introduction dates of particular products, including proposed territories or customers.
* Matters relating to actual or potential individual suppliers that might have the effect of excluding them from any market or of influencing the business conduct of firms toward such suppliers.
* Matters relating to actual or potential customers that might have the effect of influencing the business conduct of firms toward such customers.
* Individual company current or projected cost of procurement, development or manufacture of any product.
* Individual company market shares for any product or for all products.
* Confidential or otherwise sensitive business plans or strategy.

In connection with all Project Meetings, participants must do the following:

* Adhere to prepared agendas.
* Insist that meeting minutes be prepared and distributed to all participants, and that meeting minutes accurately reflect the matters that transpired.
* Consult with their respective counsel on all antitrust questions related to Project Meetings.
* Protest against any discussions that appear to violate these policies or the Antitrust Laws, leave any meeting in which such discussions continue, and either insist that such protest be noted in the minutes.

## Requirements/Standard Setting

The Project may establish standards, technical requirements and/or specifications for use (collectively, "requirements"). Participants shall not enter into agreements that prohibit or restrict any participant from establishing or adopting any other requirements. Participants shall not undertake any efforts, directly or indirectly, to prevent any firm from manufacturing, selling, or supplying any product not conforming to a requirement.

The Project shall not promote standardization of commercial terms, such as terms for license and sale.

## Contact Information

To contact the Project regarding matters addressed by this Antitrust Policy, please send an email to [antitrust@modelcontextprotocol.io](mailto:antitrust@modelcontextprotocol.io), and reference "Antitrust Policy" in the subject line.