# Group Charter Template
Source: https://modelcontextprotocol.io/community/charter-template

How to submit a charter for an MCP working group or interest group, with a link to the template.

This page links to the charter template that every working group and interest group must follow and explains how to submit a charter. The template was adopted by [SEP-2149](/seps/2149), a Specification Enhancement Proposal (SEP), and is changed, together with the rules in [Working Groups and Interest Groups](/community/working-interest-groups), by a Process SEP. Each charter lives at `docs/community/working-groups/<name>.mdx` or `docs/community/interest-groups/<name>.mdx` in the [modelcontextprotocol repository](https://github.com/modelcontextprotocol/modelcontextprotocol), records only the group's mission, scope, leadership, membership and operations, and does not restate those rules, which apply to every group. Sections marked **(WG only)** are required for working groups and optional for interest groups. To start a group, see [Forming a group](/community/working-interest-groups#forming-a-group).

## Submitting a charter

* The group must already be sponsored under [Forming a group](/community/working-interest-groups#forming-a-group).
* Copy [`.github/CHARTER_TEMPLATE.mdx`](https://github.com/modelcontextprotocol/modelcontextprotocol/blob/main/.github/CHARTER_TEMPLATE.mdx) into the charter file and replace the placeholders. Delete the `{/* */}` guidance comments or leave them as written: HTML comments break the MDX build, and `npm run format` corrupts a `{/* */}` comment that spans lines.
* Run `npm run prep`, then push.
* Open a pull request that adds the charter file, a navigation entry under Working Groups or Interest Groups in `docs/docs.json`, and a line under [Current groups](/community/working-interest-groups#current-groups).
* A Core Maintainer will review the pull request, as outlined in the [Amending or retiring a group](/community/working-interest-groups#amending-or-retiring-a-group) requirements.
* Later changes follow [Amending or retiring a group](/community/working-interest-groups#amending-or-retiring-a-group) and add a row to the charter's Changelog.

> [!NOTE]
>
> [Transports](/community/working-groups/transports) and
> [Security](/community/interest-groups/security) are filled-in examples, for a
> working group and an interest group respectively.