# Communication
Source: https://modelcontextprotocol.io/community/communication

The MCP project's communication channels, when a channel may be private, and where decisions are recorded.

This page sets out the project's communication channels, when a channel may be private, and where decisions are recorded. It was adopted by [SEP-994](/seps/994), a Specification Enhancement Proposal (SEP), and is changed by a Process SEP. The [Code of Conduct](https://github.com/modelcontextprotocol/modelcontextprotocol/blob/main/CODE_OF_CONDUCT.md) governs every channel. If you are new to the project, start at [Contributing](/community/contributing).

## Channels

| Channel | Use it for |
| - | - |
| [Discord](https://discord.gg/modelcontextprotocol) | Real-time coordination among contributors, including working group, interest group and SDK discussion |
| [Meeting calendar](https://meet.modelcontextprotocol.io/) | Open group and maintainer meetings. For how meetings run, see [Meetings and channels](/community/working-interest-groups#meetings-and-channels) |
| [GitHub Discussions](https://github.com/modelcontextprotocol/modelcontextprotocol/discussions) | Meeting agendas and notes, in the Meeting Notes categories, and announcements. Only people with write access to this repository can open a discussion. Ideas, feature requests and questions start on Discord |
| [GitHub Issues](https://github.com/modelcontextprotocol/modelcontextprotocol/issues) | Reproducible bugs, scoped documentation tasks, and CI and release tasks, filed through the issue forms. [SEPs](/community/sep-guidelines) are pull requests to `seps/`, not issues |
| [Security advisories](/community/policies#reporting-a-vulnerability) | Vulnerabilities. Never post one in a public channel |

Each SDK and project repository has its own issue tracker and Discord channel. Most have Discussions turned off and use Issues instead; this repository and the registry are the main exceptions. Vulnerability reports follow the [Security Policy](/community/policies#reporting-a-vulnerability).

## Discord

The [MCP Contributor Discord](https://discord.gg/modelcontextprotocol) is for people working on the protocol and its projects, and is where discussion of the protocol and its design starts. It is not a support channel: report a reproducible bug as an issue on the repository it affects, and start from the documentation for questions about using MCP. Do not market products or services on the server, and mention vendors only as examples relevant to the specification.

Channels are named `#general` for project-wide discussion, `#<name>-wg` and `#<name>-ig` for each working group and interest group, and `#<lang>-sdk-dev` for each SDK. Other projects have a channel such as `#inspector-dev`. Propose a new group in `#wg-ig-group-creation`. Responses are best-effort.

Channels are public by default. Private channels are restricted to designated maintainers and Community Moderators and exist only for security incidents (CVEs and protocol vulnerabilities), people and Code of Conduct matters, and coordination that needs an immediate or focused response from a limited audience. Some maintainer decision channels are read-only. A private channel is a temporary incident room, not a place for routine development. Matters concerning an individual contributor may remain private.

## Decision records

Discord is not the record. A Discord discussion heading toward a technical or governance decision must move to a GitHub Discussion. Every technical or governance decision, including a Core Maintainer outcome on a SEP, is written up in a Discussion with the `notes` label, or on the SEP's pull request. Specification changes are also recorded in the [changelog](/specification/draft/changelog), and process changes in these community pages.

A record names who decided, the context, the options considered, the rationale, and the next steps. For meeting agendas and notes, see [Meetings and channels](/community/working-interest-groups#meetings-and-channels).