# Contributing to MCP
Source: https://modelcontextprotocol.io/community/contributing

How to contribute to the Model Context Protocol specification, docs and SDKs.

MCP is an open source project that welcomes contributions from the community. You don't need a change ready to get involved.

You'll find the specification, these docs and Specification Enhancement Proposals (SEPs) in the [specification repository](https://github.com/modelcontextprotocol/modelcontextprotocol). Each SDK and tool has its own repository in the [`modelcontextprotocol`](https://github.com/modelcontextprotocol) organization.

To build with MCP, start with the [server](/docs/develop/build-server) and [client](/docs/develop/build-client) guides, the [SDK list](/docs/sdk) or the [MCP Registry](/registry/about).

If you want to invest some time in our discussions, the protocol work is organized in [working groups and interest groups](/community/working-interest-groups). Their meetings are open to anyone and are listed on [meet.modelcontextprotocol.io](https://meet.modelcontextprotocol.io/). [Meetings and channels](/community/working-interest-groups#meetings-and-channels) sets out how a meeting is announced and minuted. No invitation or role is needed to attend or speak at a meeting, to comment on a pull request, or to open an issue.

These same working groups and interest groups are represented in the Discord space.

## Where to start

**1. Join Discord**

Contributors talk about the protocol on [Discord](/community/communication#discord).

**2. Find your group**

Pick the [working group](/community/working-interest-groups#current-groups) or Discord channel that covers your area. If none fits, use `#general`.

To find work in the specification repository, read its [open issues](https://github.com/modelcontextprotocol/modelcontextprotocol/issues) or ask in the group's channel what needs doing.

The sections below cover each kind of change.

**3. Talk to the lead**

Each group's page names its leads. Post what you want to work on in the group's channel.

Anyone can join a group meeting, comment on a pull request or open an issue. Check the [calendar](https://meet.modelcontextprotocol.io/) and read the [Antitrust Policy](/community/antitrust) before you attend.

## Report a problem

[Report a vulnerability](/community/policies#reporting-a-vulnerability) in private.

For a bug, typo or unclear text in the specification or these docs, open an [issue](https://github.com/modelcontextprotocol/modelcontextprotocol/issues/new/choose). For an SDK or tool, open it in that repository.

Please don't post usage questions in the repositories. We stopped taking them there because of spam.

## Change the specification or docs

Only members of the `modelcontextprotocol` GitHub organization can open pull requests on the specification repository. Membership comes from being active on issues or in working groups and interest groups. The [Member](/community/contributor-ladder#member) role on the contributor ladder lists the requirements and who sponsors a new member.

Members follow [CONTRIBUTING.md](https://github.com/modelcontextprotocol/modelcontextprotocol/blob/main/CONTRIBUTING.md#submitting-changes). Everyone else uses the steps below. For a small fix such as a typo, a broken link or a small specification bug, the first step is enough.

**1. Raise the change**

Open an issue with the [Report a bug](https://github.com/modelcontextprotocol/modelcontextprotocol/issues/new?template=bug_report.yml) form and describe the fix. Raise anything else in the relevant working group's channel or `#general`. A member or maintainer can pick it up from there.

**2. Push a branch**

To supply the change itself, push to a fork, or to a working group repository you can write to. Fixes to the specification go in `docs/specification/draft/` and fixes to the versioned guides in `docs/docs/draft/`. The dated folders hold released versions. Keep each change to one concern. [CONTRIBUTING.md](https://github.com/modelcontextprotocol/modelcontextprotocol/blob/main/CONTRIBUTING.md) covers setup and checks.

**3. Ask for a pull request**

Link the branch in that issue or channel and ask a member or maintainer to open a pull request that credits you.

A change to the protocol itself needs a [SEP](#propose-a-protocol-change).

## Work on an SDK or tool

Inspector and the reference servers accept issues only.

**1. Read the contributing guide**

Each repository sets its own rules, and some close pull requests that have no assigned issue. If a repository has no guide, ask in its channel, such as `#python-sdk-dev`.

**2. Pick an issue**

Look for [`good first issue`](https://github.com/search?q=org%3Amodelcontextprotocol+is%3Aissue+is%3Aopen+label%3A%22good+first+issue%22\&type=issues) or `help wanted`, or open a new one. Ask to be assigned if the guide requires it.

**3. Open a pull request**

For anything larger than a small bug fix, agree on the approach in the issue before you write code.

The [SDK list](/docs/sdk) shows each SDK's [tier](/community/sdk-tiers), which sets its issue triage times.

## Propose a protocol change

Protocol changes go through a [SEP](/community/sep-guidelines). Bug fixes and clarifications [do not need one](/community/sep-guidelines#when-you-need-a-sep).

A SEP needs a [sponsor](/community/sep-guidelines#sponsors): a working group or the Core Maintainers.

**1. Check the roadmap**

See whether the idea fits the current focus on the [roadmap](/development/roadmap). SEPs within its priority areas get [expedited review](/development/roadmap#sep-prioritization).

**2. Bring it to a working group**

Raise the idea with the [working group](/community/working-interest-groups#current-groups) that covers the area, in its channel or at a meeting. If the area belongs to an interest group, that interest group can start a working group through the [forming a group](/community/working-interest-groups#forming-a-group) process, and that working group sponsors the SEP. The SEP pull request [must link to that discussion](/community/sep-guidelines#workflow).

**3. Draft a SEP the group sponsors**

Once the group reaches consensus, write a SEP that it wants to [sponsor](/community/sep-guidelines#sponsors). Until a group agrees to sponsor it, work in progress lives in a draft pull request. Include a prototype that meets the [Prototype Requirements](/community/sep-guidelines#prototype-requirements), and consider shipping the idea as an [extension](/extensions/overview) where its shape allows.

**4. Bring it to the Core Maintainers**

Follow the [workflow](/community/sep-guidelines#workflow). By this point you should be a member of the working group and have access to open pull requests on the specification repository (see [Member](/community/contributor-ladder#member)). If you do not have that access yet, the working group's leads open the pull request. The SEP's sponsor brings it to the Core Maintainers for review.

## Other ways to help

* Review open SEPs and draft specification pull requests.
* Reproduce reported bugs.
* Test SDK release candidates against the draft specification.
* Write [conformance](https://github.com/modelcontextprotocol/conformance) scenarios. A Standards Track SEP with observable protocol behavior [needs one](/community/sep-guidelines#conformance-test-requirement) to reach Final.

## Growing your role

To take on a bigger role, see the [Contributor Ladder](/community/contributor-ladder). [Governance](/community/governance) covers who decides what, and [MAINTAINERS.md](https://github.com/modelcontextprotocol/modelcontextprotocol/blob/main/MAINTAINERS.md) lists the current maintainers.

## Ground rules

* The [Code of Conduct](/community/policies#code-of-conduct) applies in every repository, channel and meeting.
* [Disclose](/community/ai-policy) any AI assistance.
* AI agents must follow [AGENTS.md](https://github.com/modelcontextprotocol/modelcontextprotocol/blob/main/AGENTS.md), which limits when they can open issues and pull requests.
* Contributions are [licensed](/community/policies#licensing-and-intellectual-property) under Apache-2.0 for code and specifications and CC-BY-4.0 for other documentation.