# Contributor Ladder
Source: https://modelcontextprotocol.io/community/contributor-ladder

The contributor roles in the MCP project, what each requires and grants, and how people move between them.

This page defines the contributor roles in the MCP project, what each requires and grants, and how people move between them. It was adopted by [SEP-2148](/seps/2148), a Specification Enhancement Proposal (SEP), and is changed by a Process SEP. Authority between roles is defined in [Governance](/community/governance#roles), and the group-level roles (WG Member, WG Lead, IG Facilitator) in [Working Groups and Interest Groups](/community/working-interest-groups).

## Roles at a glance

| Role | What it is | Access granted | Minimum time |
| - | - | - | - |
| [Contributor](#contributor) | Anyone who has contributed to MCP in any form | None. Issues and group meetings are open to all. [Pull requests](/community/contributing#change-the-specification-or-docs) vary by repository | None |
| [Member](#member) | Established, active contributor | GitHub organization membership, triage rights | 2-3 months of active participation |
| [Maintainer](#maintainer) | Steward of a named area (an SDK, a tool, a docs area, a group) | Merge rights in the area, listed in [`MAINTAINERS.md`](https://github.com/modelcontextprotocol/modelcontextprotocol/blob/main/MAINTAINERS.md) | 6 months as Member |
| [Core Maintainer](#core-maintainer) | Project-wide technical leadership. Authority in [Governance](/community/governance#roles) | Administrative rights on all repositories | By invitation after sustained Maintainer contribution |
| [Lead Maintainer](#lead-maintainer) | Founding role. Authority in [Governance](/community/governance#roles) | Administrative rights on all repositories and infrastructure | Founders and their successors only |
| [Community Moderator](#community-moderator) | Code of Conduct enforcement and incident handling | Moderation tools on Discord and GitHub Discussions | Member status, parallel track |

Timelines are minimums, advancement is discretionary, and an exception requires Core Maintainer approval with written rationale. Code, specification text, documentation, triage, security work, community work and moderation all count equally toward every role.

## Contributor

A Contributor is anyone who has contributed to MCP in any form: issues, pull requests, group discussion, documentation, or help to others. There are no formal requirements. Start at [Contributing](/community/contributing#where-to-start) and join the channels listed in [Communication](/community/communication). Pull requests on the specification repository are opened by [Members](#member). Other repositories set their own rules in their contributing guides.

## Member

**Requirements.** Several contributions to MCP, including at least one merged pull request or accepted contribution. Ongoing engagement over 2-3 months rather than one-off contributions. Two-factor authentication enabled on GitHub. No objection from existing Members within 7 days of nomination.

**Sponsorship and approval.** Sponsored by two Members or Maintainers from different organizations, or by one Core Maintainer or Lead Maintainer. Approved by no-objection.

**Duties.** Respond to issues and pull requests assigned to you. Help onboard new contributors when you can. Follow the [Code of Conduct](https://github.com/modelcontextprotocol/modelcontextprotocol/blob/main/CODE_OF_CONDUCT.md).

**Privileges.** GitHub organization membership with triage rights. Can be assigned issues and pull requests and use review commands such as `/lgtm`. Can open pull requests on the specification repository, as set out in [Contributing](/community/contributing#change-the-specification-or-docs). Eligible to serve as WG Lead or IG Facilitator. The member lists in the [access repository](https://github.com/modelcontextprotocol/access) are the roster. No separate list is published.

**Minimum time.** 2-3 months of active participation.

## Maintainer

**Requirements.** Six or more months as a Member with sustained contributions. Leadership or ownership of something concrete: an SDK, a tool, a documentation area, a working or interest group, or a significant initiative. Acting for the project over the interests of any employer. Knowledge of the [roadmap](/development/roadmap), the [design principles](/community/design-principles) and how the area is used in practice. Completed security and governance onboarding.

**Sponsorship and approval.** Sponsored by one Maintainer or Core Maintainer. Approved by Core Maintainers.

**Duties.**

* Own the operational health of the area, including test stability, documentation currency, the release process and milestone planning.
* Review escalated decisions within the timelines under [Escalation](#escalation), and make sure proposals that reach Core Maintainers are refined and account for ecosystem-wide impact.
* Mentor Members and sponsor future Maintainers.
* Speak for the area's users, represent MCP externally when asked, and take part in roadmap and governance discussions and in the project's GitHub and Discord channels.

**Privileges.** Merge rights in owned areas. May sponsor Members, Maintainers and SEPs (see [SEP Guidelines](/community/sep-guidelines#sponsors)). Included in roadmap and prioritization discussions. Listed in [`MAINTAINERS.md`](https://github.com/modelcontextprotocol/modelcontextprotocol/blob/main/MAINTAINERS.md).

**Minimum time.** 6 months as Member.

### Release managers

Primary and secondary release managers are selected from the project's [Maintainers](#maintainer).

Maintainers can nominate themselves for these roles. A candidate is selected when more than half of the [Core Maintainers](#core-maintainer) vote in favor. The voting group includes Lead Maintainers but not emeritus members.

If a release manager becomes unavailable, Core Maintainers can select a replacement through the same nomination and voting process.

The secondary release manager becomes the primary release manager for the following release. Core Maintainers select a new secondary release manager before planning for that release begins. The primary release managers for the first release do not need to have served as secondary release managers.

The primary release manager coordinates:

* The release calendar
* SEP review scheduling
* Soft and hard freezes
* SDK readiness
* Release publication
* Release communications

The secondary release manager helps maintain the [SEP review queue](/community/release-cycle#sep-review-queue) and handoff notes while preparing to lead the next release cycle.

Release cycles overlap by two months. During the overlap, the secondary release manager is also the primary release manager for the following cycle and leads its planning with the new secondary release manager.

The outgoing primary release manager remains accountable for the current release until it is published. On release day, the release managers complete the handoff notes with outstanding issues and their owners.

After each release, the release managers publish a retrospective. It covers SEP review queue wait times, readiness at soft freeze, SDK beta availability, critical fixes after hard freeze, and release manager workload while cycles overlap.

A release manager who is blocked can escalate the decision to the Core Maintainers.

Core Maintainers accept or reject SEPs and approve any change after hard freeze. They also make sure that release managers have the access and resources they need, and invite them to Core Maintainer meetings.

The [release cycle](/community/release-cycle) defines the schedule and deadlines, and the [maintainer roster](https://github.com/modelcontextprotocol/modelcontextprotocol/blob/main/MAINTAINERS.md#release-managers) lists the current release managers.

## Core Maintainer

**Requirements.** Six or more months as a Maintainer or in equivalent standing. Demonstrated judgment on project-wide decisions. Trusted across organizations.

**Sponsorship and approval.** Nominated by a majority of Core Maintainers and approved by Lead Maintainers, or appointed directly by Lead Maintainers. Removal is by Lead Maintainers (see [Governance](/community/governance#roles)).

**Duties.** Steward the design principles and the roadmap, and hold to long-term restraint in protocol evolution. Decide contested and cross-cutting technical questions and governance matters under the [decision process](/community/governance#decision-process). Represent the project externally, plan succession, and watch community health. Attend the Core Maintainer meeting every two weeks and [Steering Group](/community/governance#roles) meetups.

**Privileges.** Vote on SEPs and governance matters. Approve Maintainers, breaking changes and major specification revisions. Administrative rights on all MCP repositories. Listed in [`MAINTAINERS.md`](https://github.com/modelcontextprotocol/modelcontextprotocol/blob/main/MAINTAINERS.md).

**Minimum time.** By invitation after sustained Maintainer contribution.

The group is kept small and delegates to Maintainers, WG Leads and IG Facilitators rather than growing. When evaluating candidates, Core Maintainers consider whether it reflects the breadth of MCP adoption, including enterprise adopters running MCP in production.

## Lead Maintainer

Lead Maintainer is the founding role, held for life, with no advancement path into it. A Lead Maintainer holds every Core Maintainer duty and privilege plus the powers listed in [Governance](/community/governance#roles) (veto, appointment and removal of Core Maintainers, acting alone).

### Succession

If a Lead Maintainer leaves the role for any reason, succession begins on their written notice or, if they cannot give notice, when the remaining Lead Maintainers or the Core Maintainers determine that the Lead Maintainer is unable to continue serving.

While one or more Lead Maintainers remain, they appoint the successor, by majority vote if more than one remains, and continue to govern until the successor is appointed. If no Lead Maintainers remain, the Core Maintainers appoint a successor by majority vote within 30 days, and the project operates by two-thirds vote of Core Maintainers until a new Lead Maintainer is appointed.

## Community Moderator

**Requirements.** Member status. Composure and good judgment in community interactions. Working knowledge of the [Code of Conduct](https://github.com/modelcontextprotocol/modelcontextprotocol/blob/main/CODE_OF_CONDUCT.md). Discretion and fairness in sensitive situations.

**Sponsorship and approval.** Sponsored and approved by one Core Maintainer or Lead Maintainer. Core Maintainers may remove a moderator for failure to uphold moderation standards or for Code of Conduct violations. A moderator may step down at any time.

**Duties.**

* Watch community channels, including Discord and GitHub Discussions, for Code of Conduct violations.
* Triage and respond to Code of Conduct reports, and escalate serious or complex incidents to Core Maintainers.
* Coordinate with other moderators so that enforcement is consistent.
* Record moderation actions and keep incident details confidential.
* Recuse from any incident you are party to. Those incidents go directly to Core Maintainers.

**Privileges.** Moderation rights and tools on Discord and GitHub Discussions, and access to private moderator channels. May warn, mute or temporarily ban users for Code of Conduct violations. Listed in [`MAINTAINERS.md`](https://github.com/modelcontextprotocol/modelcontextprotocol/blob/main/MAINTAINERS.md#community-moderators).

**Minimum time.** None beyond Member status.

Community Moderator is a parallel track that may be held alongside any other role and is not a prerequisite for technical advancement. Moderation work counts toward every role.

## Leading a working or interest group

WG Lead and IG Facilitator require Member status, not Maintainer status, and the work counts toward advancement to Maintainer. Their requirements, sponsorship and duties are defined in [Working Groups and Interest Groups](/community/working-interest-groups#leadership).

## Advancement process

You may nominate yourself or be nominated by a sponsor. Self-nominees still need the sponsors listed below.

1. The nominee or a sponsor opens an issue in the [specification repository](https://github.com/modelcontextprotocol/modelcontextprotocol) using the nomination template, with links to the contributions that meet the role's requirements.
2. Sponsors confirm their support in the thread.
3. A 7-day community comment period runs.
4. The approving body decides and records the outcome in the thread.
5. Access is provisioned through the [access repository](https://github.com/modelcontextprotocol/access) and the new role-holder completes onboarding.

| Role | Sponsors | Approved by |
| - | - | - |
| Member | 2 Members or Maintainers from different organizations, or 1 Core or Lead Maintainer | No objection from existing Members within 7 days |
| Maintainer | 1 Maintainer or Core Maintainer | Core Maintainers |
| Core Maintainer | Nominated by a majority of Core Maintainers | Lead Maintainers, who may instead appoint directly |
| Community Moderator | 1 Core or Lead Maintainer | The sponsoring Core or Lead Maintainer |

## Escalation

Decisions are made at the lowest level that owns the matter and are recorded in writing. Maintainers, WG Leads and IG Facilitators handle day-to-day decisions within their scope. Core Maintainers act on escalation, on cross-cutting questions, and where a process requires them, such as specification changes and Maintainer approval. Lead Maintainers act only on contested governance decisions or when Core Maintainers cannot reach a decision. Escalate only when you are blocked, when the decision has project-wide effect, or when a process on these pages requires it.

| Issue type | First escalation | Second escalation | Response time |
| - | - | - | - |
| Technical disagreement in a pull request | Maintainer in scope | Core Maintainer | 5 business days |
| Technical disagreement in a working group | WG Lead | Core Maintainer | 5 business days |
| Technical disagreement in an interest group | IG Facilitator | Core Maintainer | 5 business days |
| Disagreement with a WG Lead or IG Facilitator | Core Maintainer | Lead Maintainer | 7 business days |
| Disagreement with a Maintainer decision | Core Maintainer | Lead Maintainer | 7 business days |
| Disagreement among Core Maintainers | Lead Maintainer | None | 10 business days |
| Code of Conduct violation | Community Moderator | Core Maintainer | Immediate |
| Security issue | Core Maintainer | Lead Maintainer | Immediate |

A vulnerability is reported through a private advisory first (see [Reporting a vulnerability](/community/policies#reporting-a-vulnerability)). The security row is the maintainer-internal escalation once a report exists.

Maintainers who learn of an actively exploited vulnerability or a severe incident must follow the [EU Cyber Resilience Act (CRA) escalation rule](/community/policies#eu-cyber-resilience-act-cra-stewardship). They must notify a Core Maintainer or Lead Maintainer immediately in `#security-disclosures` on Discord while they fix the problem, and that Core Maintainer or Lead Maintainer works with the Linux Foundation CRA steward.

To escalate:

1. Document the decision, the options considered and the points of disagreement.
2. Present it to the escalation authority with a clear ask.
3. The escalation authority gives binding guidance, asks for more information, or escalates further.

Disputes inside a working or interest group follow [Working Groups and Interest Groups](/community/working-interest-groups#escalation), which lists the disputes that go straight to Core Maintainers and requires that the Core Maintainer designated to resolve a group dispute share no organizational affiliation with the parties.

## Inactivity, stepping down and removal

### Inactivity

Members with no contributions for 3 months may be moved to emeritus status. Returning Members go through a simplified re-familiarization. Maintainers with no contributions for 6 months may be moved to emeritus status after Core Maintainer review, and the move revokes their merge rights. Returning Maintainers repeat the security and governance onboarding. Lead Maintainers review a Core Maintainer after 6 months without participation in governance or technical decisions and may move them to emeritus status. Core Maintainers should say early when their availability drops.

### Stepping down

You may step down from any role for any reason. Tell the WG Lead, IG Facilitator, Maintainer or Core Maintainer you work with, hand over open work, and move to emeritus status.

### Emeritus status

Emeritus role-holders keep their recognition in [`MAINTAINERS.md`](https://github.com/modelcontextprotocol/modelcontextprotocol/blob/main/MAINTAINERS.md) and release notes and hold no duties or privileges.

### Removal

A role may be revoked for Code of Conduct violations or sustained non-participation, following appropriate review.