# Design Principles
Source: https://modelcontextprotocol.io/community/design-principles

The core design principles that guide the development of the Model Context Protocol.

These principles guide how we evaluate protocol proposals, weigh tradeoffs, and evolve MCP. They apply to [Specification Enhancement Proposals](/community/sep-guidelines) (SEPs) and [extensions](/extensions/overview), and are distinct from the specification's [architectural design principles](/specification/latest/architecture#design-principles), which describe how servers and clients are built. Core Maintainers cite them when accepting or rejecting SEPs. A proposal that cuts against a principle should say so and argue why. When two principles conflict, they are weighed against each other, not ranked.

## Convergence over choice

There should be one way to solve a problem in MCP. Rather than supporting multiple approaches that fragment the ecosystem, we choose a single well-designed path, accepting harder decisions upfront to deliver a more cohesive protocol.

[Extensions](/extensions/overview) are where convergence gets tested; the specification is where it gets committed.

## Composability over specificity

MCP provides foundational primitives: resources, tools, and prompts. We don't add protocol features for use cases that can be constructed from these existing building blocks. This keeps the surface area small and implementations simple. Extensions like [MCP Apps](/extensions/apps/overview) and [Tasks](/extensions/tasks/overview) capture the patterns that emerge.

## Interoperability over optimization

MCP runs across clients, servers, and models of widely varying sophistication. We favor features that degrade gracefully over those that only work when every participant is equally capable. Capability negotiation makes this concrete: participants declare what they support, and the protocol adapts rather than assumes.

## Stability over velocity

Adding to a protocol as widely adopted as MCP is easy. Removing from it is nearly impossible. Every addition is a permanent commitment and a cost for client implementers to support. We move deliberately, knowing that "no" today leaves the door open while "yes" closes it forever. We optimize for decades, not quarters. Removal, when it happens, follows [Feature Lifecycle and Deprecation](/community/feature-lifecycle).

## Capability over compensation

Models improve faster than protocols evolve. We avoid adding permanent structure to work around limitations that are likely temporary: the limitation fades, but the complexity remains.

This is not license to ignore today's reality. Optional context that weaker models lean on and stronger ones ignore costs nothing. But when a proposal exists primarily because current models struggle without it, we ask whether they will outgrow the need before we can shed the weight.

## Demonstration over deliberation

MCP values working implementations over theoretical debates, and evidence from real usage over hypothetical arguments. We encourage contributors to prototype rather than design by committee. A SEP needs a working [prototype](/community/sep-guidelines#prototype-requirements) before it can be accepted.

## Pragmatism over purity

MCP makes practical tradeoffs in service of adoption and usability. We don't pursue theoretical elegance at the cost of real-world utility. When a "correct" design creates friction for implementers, we consider whether a "good enough" design better serves the ecosystem. This means accepting some inconsistency, some historical accidents, and some decisions we might make differently with hindsight.

## Standardization over innovation

MCP standardizes patterns that have already proven valuable. We look for conventions that work across multiple implementations and codify them, rather than inventing new paradigms and hoping they'll be adopted. New patterns are best tried in [extensions](/extensions/overview) first.