# Feature Lifecycle and Deprecation
Source: https://modelcontextprotocol.io/community/feature-lifecycle

How individual MCP specification features move through Active, Deprecated, and Removed states, and the timeline implementers can plan against.

This page defines how a feature of the MCP specification is deprecated and
later removed, and the obligations that follow for SDKs. It was adopted by
[SEP-2596](/seps/2596), a Specification Enhancement Proposal (SEP), and is
changed by a Process SEP. Features
currently Deprecated or scheduled for removal are listed in the
[Deprecated registry](/specification/draft/deprecated).

## Scope

This policy governs **features** of the MCP core specification: protocol
messages, capabilities, transports, schema types, and normative behavioral
requirements. The revision lifecycle of the specification document itself
(Draft, Current, Final) is defined in the [versioning guide](/docs/learn/versioning).

## Feature States

A specification feature is in exactly one of three states:

| State | Meaning | Implementer expectation |
| - | - | - |
| **Active** | The feature is part of the Current specification revision. | Implement per the feature's normative requirements. |
| **Deprecated** | The feature remains in the specification but is scheduled for removal. A migration path is documented (see below). | New implementations should not adopt the feature. Existing implementations should migrate before the earliest removal date. |
| **Removed** | The feature has been deleted from `draft` and will be absent from the next Current revision. It remains documented in the Final revision it last appeared in. | Implementations targeting that next Current revision must not depend on the feature. |

A Deprecated feature may be restored to Active by a SEP that supersedes the
deprecation SEP and documents the changed circumstances. Restoration follows
the same approval path as deprecation. If the feature is later deprecated
again, the minimum deprecation window in
[Deprecating a Feature](#deprecating-a-feature) is measured afresh from the
revision in which the new deprecation takes effect.

### SDKs

Removal from the specification does not oblige an SDK to drop the feature from
releases. That timeline is governed by the SDK's own revision-support policy.

## Deprecating a Feature

A feature may be proposed for deprecation when:

* it has been superseded by another feature that covers the same use cases,
* it presents a security, privacy, or interoperability risk that cannot be
  mitigated in place,
* ecosystem telemetry or SDK maintainer consensus indicates negligible adoption
  relative to its maintenance cost,
* the Core Maintainers deem it appropriate for any other reason.

Deprecation requires a SEP (see [SEP Guidelines](/community/sep-guidelines)).
The deprecation SEP must:

1. Identify the feature by name and link to its definition in `schema.ts`
   (where applicable) and the specification prose.
2. State the rationale against the criteria above.
3. Document the migration path, or state explicitly that none is required. If
   the migration path names a replacement feature, that feature must be Active
   in the revision in which the deprecation takes effect; the replacement and
   the deprecation may land in the same revision.
4. Specify the **minimum deprecation window**: the number of months, at least
   twelve, that the feature must remain Deprecated. The feature's **earliest
   removal** is the first specification revision released as Current on or
   after the window elapses.

When the deprecation SEP is accepted, its author makes the following changes
to the draft specification in the SEP's pull request, and the sponsor verifies
them before setting `final` (see
[SEP Guidelines](/community/sep-guidelines#workflow)):

* Add a `@deprecated` JSDoc tag to the feature's entry in `schema.ts`,
  referencing the deprecation SEP and the revision in which the deprecation
  takes effect.
* Add a deprecation notice with the same information to the feature's
  specification prose.
* Record the deprecation in that revision's `changelog.mdx` under a
  "Deprecated" heading. "Deprecated" and "Removed" are standing changelog
  headings alongside Major/Minor/Other.
* List the feature in the [deprecated registry](#the-deprecated-registry) with
  its deprecation SEP, the revision in which it became Deprecated, its
  migration path, and its earliest removal.

The feature becomes Deprecated when the revision carrying these edits is
released as Current (see [versioning guide](/docs/learn/versioning)), and the
minimum deprecation window is counted from that release, not from the date the
SEP reaches Final.
[SEP-2577](/seps/2577) is a worked example of a deprecation SEP.

## The Deprecated Registry

[`docs/specification/draft/deprecated.mdx`](/specification/draft/deprecated) is
the single list of every feature in a Deprecated or Removed state.

## Tier 1 SDK Obligations

Once the revision in which a feature becomes Deprecated is released as Current,
Tier 1 SDKs:

* Must mark the corresponding API surface deprecated using the language's
  native mechanism (for example `@Deprecated` in Java, `[Obsolete]` in .NET,
  `@deprecated` JSDoc in TypeScript, the `Deprecated:` doc convention in Go) in
  their next release, referencing the deprecation SEP and the earliest removal
  date where the mechanism permits.
* Should emit a runtime warning when a deprecated feature is exercised, using
  the language's idiomatic mechanism (for example Python's
  `DeprecationWarning`, Node.js's `process.emitWarning`, or a configurable
  logger).

A Tier 1 SDK that consistently fails to surface a Deprecated feature is subject
to [tier relegation](/community/sdk-tiers#tier-relegation).

## Removing a Feature

After the minimum deprecation window has elapsed, Core Maintainers may remove
the feature when preparing a release. The removal is recorded in
`changelog.mdx` under the "Removed" heading and in the
[registry](#the-deprecated-registry). Any change to the original deprecation or
removal, such as extending or shortening the timeline
([Expedited removal](#expedited-removal)) or restoring the feature to Active
([Feature states](#feature-states)), requires a SEP. A feature may remain
Deprecated indefinitely.

## Expedited Removal

The twelve-month minimum window may be shortened when the feature presents an
active security risk, meaning a vulnerability with a published security
advisory or documented in-the-wild exploitation for which no in-place
mitigation exists. Shortening the window requires Core Maintainer approval
under the [governance decision process](/community/governance#decision-process),
recorded in the deprecation SEP or, where the risk surfaces after that SEP is
already Final, in a short expedited-removal SEP that references it. The
shortened window must still provide at least ninety days between the feature
becoming Deprecated and its earliest removal.

## Roles

Any contributor may propose a deprecation, extension, or restoration through
a SEP with a sponsor (see [SEP Guidelines](/community/sep-guidelines#sponsors)).
Core Maintainers approve deprecations, removal timing, extensions,
restorations, and expedited removals under the
[governance decision process](/community/governance#decision-process), subject
to Lead Maintainer veto (see [Governance](/community/governance#roles)).