# Governance and Stewardship
Source: https://modelcontextprotocol.io/community/governance

Learn about the Model Context Protocol's governance structure and how to participate in the community

The Model Context Protocol (MCP) follows a formal governance model to ensure transparent decision-making and community participation. This document outlines how the project is organized and how decisions are made.

## General Project Policies

Model Context Protocol has been established as **Model Context Protocol a Series of LF Projects, LLC**. Policies applicable to Model Context Protocol and participants in Model Context Protocol, including guidelines on the usage of trademarks, are located at [https://www.lfprojects.org/policies/](https://www.lfprojects.org/policies/). Governance changes approved as per the provisions of this governance document must also be approved by LF Projects, LLC.

Model Context Protocol participants acknowledge that the copyright in all new contributions will be retained by the copyright holder as independent works of authorship and that no contributor or copyright holder will be required to assign copyrights to the project.

Except as described below, all code and specification contributions to the project must be made using the Apache License, Version 2.0 (available here: [https://www.apache.org/licenses/LICENSE-2.0](https://www.apache.org/licenses/LICENSE-2.0)) (the "Project License").

All outbound code and specifications will be made available under the Project License. The Core Maintainers may approve the use of an alternative open license or licenses for inbound or outbound contributions on an exception basis.

All documentation (excluding specifications) will be made available under Creative Commons Attribution 4.0 International license, available at: [https://creativecommons.org/licenses/by/4.0](https://creativecommons.org/licenses/by/4.0).

## Technical Governance

The MCP project adopts a hierarchical structure, similar to Python, PyTorch, and other open source projects:

| Role | Scope |
| - | - |
| **Lead Maintainers (BDFL)** | Final decision authority |
| **Core Maintainers** | Overall project direction |
| **Maintainers** | Working Groups, SDKs, components |
| **Contributors** | Issues, PRs, discussions |

* **Contributors** file issues, make pull requests, and contribute to the project.
* **Maintainers** drive components within the MCP project, such as SDKs, documentation, and Working Groups.
* **Core Maintainers** drive the overall project direction and oversee contributors and maintainers.
* **Lead Maintainers** are the final decision makers (also known as BDFL - Benevolent Dictator for Life).

Together, Maintainers, Core Maintainers, and Lead Maintainers form the **MCP Steering Group**.

All maintainers are expected to have a strong bias towards MCP's design philosophy. Membership in the technical governance process is for individuals, not companies. That is, there are no seats reserved for specific companies, and membership is associated with the person rather than the company employing that person.

### Communication Channels

Technical governance is facilitated through a shared [Discord server](https://discord.gg/modelcontextprotocol) for all maintainers. Each maintainer group can choose additional communication channels, but all decisions and their supporting discussions must be recorded and made transparently available on the Discord server.

### Roles

The [Contributor Ladder](/community/contributor-ladder) is the canonical definition of each role — its requirements, responsibilities, privileges, advancement process, and inactivity policy. This section gives a conceptual overview of how the roles relate to governance.

**Maintainers** steward specific areas such as SDKs, documentation, or [Working Groups](/community/working-interest-groups). They make decisions for their area independently and escalate to Core Maintainers when needed. Maintainers have write access to their respective repositories.

**Core Maintainers** steer the MCP specification and overall project direction. They can veto Maintainer decisions by majority vote, resolve disputes, and appoint or remove Maintainers. Core Maintainers have admin access to all MCP repositories but use the same pull-request workflow as outside contributors.

**Lead Maintainers** hold final authority and can veto any decision by Core Maintainers or Maintainers — the role commonly known as Benevolent Dictator for Life (BDFL). Lead Maintainers appoint and remove Core Maintainers, and are administrators on all project infrastructure. They are part of the Core Maintainer group and are expected to publicly articulate their reasoning.

The [Contributor Ladder](/community/contributor-ladder) also defines the **Member** and **Community Moderator** roles, which sit outside the Steering Group.

### Decision Process

The Core Maintainer group meets every two weeks to discuss and vote on proposals, as well as discuss any topics needed. The shared Discord server can be used to discuss and vote on smaller proposals if needed.

The Lead Maintainer, Core Maintainer, and Maintainer group should attempt to meet in person every three to six months.

### Amendments

Only Lead Maintainers can propose amendments to this governance structure. An amendment takes effect when two-thirds of all Core Maintainers approve it.

An amendment proposal must:

1. Be submitted in writing, with a clear rationale for the change.
2. Include the specific language that modifies the existing governance provisions.
3. Allow a comment period of at least five days before the vote.
4. Be decided by a recorded vote of the Core Maintainers.

Approved amendments also need the approval of LF Projects, LLC, as described in [General Project Policies](#general-project-policies).

## Processes

Core Maintainers and Lead Maintainers are responsible for all aspects of Model Context Protocol, including documentation, issues, suggestions for content, and all other parts under the [MCP project](https://github.com/modelcontextprotocol). Maintainers are responsible for documentation, issues, and suggestions of content for their area of the MCP project, but are encouraged to partake in general maintenance of the MCP projects.

Maintainers, Core Maintainers, and Lead Maintainers should use the same contribution process as external contributors, rather than making direct changes to repos. This provides insight into intent and opportunity for discussion.

### Working Groups and Interest Groups

MCP collaboration and contributions are organized around two structures: [Working Groups and Interest Groups](/community/working-interest-groups).

* **Interest Groups** identify and articulate problems that MCP should address through open discussions
* **Working Groups** develop concrete solutions by producing deliverables like SEPs or implementations

For details on how to create, participate in, and facilitate these groups, see the [Working and Interest Groups](/community/working-interest-groups) documentation.

### Specification Enhancement Proposals (SEPs)

Proposed changes to the specification must be submitted as [Specification Enhancement Proposals (SEPs)](/community/sep-guidelines). SEPs are the primary mechanism for proposing major new features, collecting community input, and documenting design decisions.

For the complete SEP process, format requirements, and status workflow, see the [SEP Guidelines](/community/sep-guidelines).

### Maintenance Responsibilities

Components without dedicated maintainers (such as documentation) fall under Core Maintainer responsibility. These follow standard contribution guidelines through pull requests, with maintainers handling reviews and escalating to Core Maintainer review for any significant changes.

Core Maintainers and Maintainers are encouraged to improve any part of the MCP project, regardless of formal maintenance assignments.

## Communication

### Core Maintainer Meetings

The Core Maintainer group meets on a bi-weekly basis to discuss proposals and the project. Notes on proposals should be made public. The Core Maintainer group will strive to meet in person every 3-6 months.

### Public Chat

The MCP project maintains a [public Discord server](https://discord.gg/modelcontextprotocol) with open chats for interest groups. The MCP project may have private channels for certain communications.

## Nominating, Confirming, and Removing Maintainers

Membership in maintainer groups is given to **individuals** on a merit basis after demonstrated expertise and alignment with MCP's direction. Membership is associated with the person, not their employer, and has no term limit.

The nomination process, sponsorship requirements, review timeline, and inactivity criteria for each role are defined in the [Contributor Ladder's Advancement Process](/community/contributor-ladder#advancement-process).

## Current Lead Maintainers

* David Soria Parra
* Den Delimarsky

## Current Core Maintainers

* Peter Alexander
* Caitie McCaffrey
* Kurtis Van Gent
* Clare Liguori
* Paul Carleton
* Nick Cooper

## Emeritus

* Justin Spahr-Summers (Co-Inventor, Lead Maintainer Emeritus)
* Basil Hosmer (Core Maintainer Emeritus)
* Che Liu (Core Maintainer Emeritus)
* Nick Aldridge (Core Maintainer Emeritus)

## Current Maintainers and Working Groups

Refer to [the maintainer list](https://github.com/modelcontextprotocol/modelcontextprotocol/blob/main/MAINTAINERS.md).