# Project Policies
Source: https://modelcontextprotocol.io/community/policies

The standing policies that apply to everyone who takes part in the MCP project, and where each one is defined.

This page lists the policies that apply to everyone who takes part in the MCP project: in meetings, on Discord, and in every repository under the [`modelcontextprotocol`](https://github.com/modelcontextprotocol) organization. Group Leads and Facilitators link it from meeting agendas.

## Code of Conduct

The [Code of Conduct](https://github.com/modelcontextprotocol/modelcontextprotocol/blob/main/CODE_OF_CONDUCT.md) governs every channel, repository and meeting. Send reports to [mcp-coc@anthropic.com](mailto:mcp-coc@anthropic.com). The [Community Moderators](https://github.com/modelcontextprotocol/modelcontextprotocol/blob/main/MAINTAINERS.md#community-moderators) handle them under the [Contributor Ladder](/community/contributor-ladder#community-moderator) and escalate to Core Maintainers when needed.

## Antitrust

Participants often work for competing organizations. MCP is organized as Model Context Protocol a Series of LF Projects, LLC, so the [LF Projects policies](https://www.lfprojects.org/policies/), including its antitrust policy, apply to all participants. The project's own [Antitrust Policy](/community/antitrust) sets out how meetings and standard-setting discussions are conducted.

## Licensing and intellectual property

Code and specification contributions are made under the Apache License 2.0 and other documentation under CC-BY-4.0, with no copyright assignment. The governing text is [General Project Policies](/community/governance#general-project-policies).

## AI-assisted contributions

The [AI Contribution Policy](/community/ai-policy) sets out the rules for using AI when contributing to the project.

## Reporting a vulnerability

> [!WARNING]
>
> Do not report security issues in public issues, discussions or pull requests.

Open a private advisory on the affected repository at `github.com/modelcontextprotocol/<repo>/security/advisories/new`. Private vulnerability reporting is enabled on the specification repository and on every official SDK and project repository. Before filing, read [SECURITY.md](https://github.com/modelcontextprotocol/modelcontextprotocol/blob/main/SECURITY.md): it says [what to include](https://github.com/modelcontextprotocol/modelcontextprotocol/blob/main/SECURITY.md#what-to-include), describes the [trust model and the behaviors that are intentional rather than vulnerabilities](https://github.com/modelcontextprotocol/modelcontextprotocol/blob/main/SECURITY.md#intended-behaviors-and-trust-model) (stdio command execution, denial of service by a stdio peer, server side effects, LLM-driven tool invocation), and lists [what remains in scope](https://github.com/modelcontextprotocol/modelcontextprotocol/blob/main/SECURITY.md#what-remains-in-scope).

A private advisory is also the project's emergency security reporting mechanism. Report actively exploited vulnerabilities and severe incidents through a private advisory on the affected repository. State at the start of the report that the vulnerability is being actively exploited or that an incident is under way.

The maintainers who receive a report coordinate the fix and advisory across every affected SDK so that advisories are released together, and raise it with the specification maintainers when the root cause is in the specification (see [SDK Vulnerability Disclosure](https://github.com/modelcontextprotocol/modelcontextprotocol/blob/main/SECURITY.md#sdk-vulnerability-disclosure)). CVEs are assigned through GitHub's CNA. Questions that are not themselves a report, including which repository to file against, go to the [Security Interest Group](/community/interest-groups/security) in `#security-ig`.

## EU Cyber Resilience Act (CRA) stewardship

The Model Context Protocol project publishes software, including the official SDKs, that is ultimately intended for commercial activities. The project is supported under the [Linux Foundation CRA stewardship framework](https://www.linuxfoundation.org/security). See the Linux Foundation's [CRA guidance for open source projects](https://bestpractices.linuxfoundation.org/regulatory/cra/index.html) for more on what the CRA asks of projects like this one.

Maintainers who learn of an actively exploited vulnerability or a severe incident, such as a compromise of the release process, must notify a Core Maintainer or Lead Maintainer immediately in `#security-disclosures` on [Discord](/community/communication#discord), while they fix the problem and never instead of fixing it. That Core Maintainer or Lead Maintainer contacts the Linux Foundation CRA steward at [steward@linuxfoundation.org](mailto:steward@linuxfoundation.org) and works with the steward from then on, so the project speaks to the steward with one voice. The CRA sets short deadlines for the steward's reports, starting with an early warning within 24 hours and a fuller notification within 72 hours. The advisory, if there is one, records when the project first learned of the problem and when the steward was notified.

A vulnerability with no evidence of exploitation is not a CRA escalation event. Other maintainers do not contact the steward directly, and reporters must use a private advisory.

## Communication and records

[Communication](/community/communication) sets out which channel is for what, when a channel may be private, and where decisions are recorded.