# Release Cycle
Source: https://modelcontextprotocol.io/community/release-cycle

Release milestones and deadlines for SEP authors and SDK maintainers.

MCP specification releases are published every six months, generally on the last Tuesday of March and September.

## Schedule

Each release has an eight-month cycle. Planning for the next release starts **2 months** before the current release is published. [Release managers](/community/contributor-ladder#release-managers) publish the exact milestone dates for each release on the [releases page](https://voting.modelcontextprotocol.io/p/releases) at the start of planning. Milestone intervals are measured in calendar months.

Specification versions use the release date in [`YYYY-MM-DD` format](/docs/learn/versioning).

![March and September release cycles, each with planning, Core Maintainer review, and stabilization. The cycles overlap by two months, and releases are six months apart.](https://mintcdn.com/mcp/DlhTaFDK8kDED8OR/images/release-cycle-timeline-light.svg?fit=max\&auto=format\&n=DlhTaFDK8kDED8OR\&q=85\&s=6dc770fc8b4f5f5946565b53b831b99b)

Eight-month cycles overlap by two months. Releases are six months apart.

## Milestones

| Milestone | Before release | Outcome |
| - | - | - |
| Planning begins | 8 months | Core Maintainers propose a roadmap and gather feedback from maintainers and working groups. |
| Core Maintainer review opens | 6 months | Priorities are published and scheduled SEP reviews begin. |
| Soft freeze | 2.5 months | Review closes. Included SEPs must be [Final](/community/sep-guidelines#workflow) and merged. |
| Next-cycle planning begins | 2 months | Planning for the following release starts. |
| SDK beta | 1.5 months | Tier 1 SDKs publish betas supporting the frozen specification. |
| Hard freeze | 1 month | Specification changes are restricted to critical fixes. |
| Release | 0 months | The specification, release notes, implementation and migration guidance, and SDK readiness summary are published. |

During planning, Core Maintainers publish priorities for the next six to twelve months in the [roadmap](/development/roadmap), along with dependencies across working groups and SDKs. Proposals that align with the roadmap receive review priority, but a place on the roadmap does not guarantee acceptance or inclusion in a particular release.

### Soft freeze

At soft freeze, **2.5 months** before release, the release scope is fixed:

* Release managers publish the frozen scope and the list of deferred proposals.
* Until hard freeze, only bug fixes, polish, and clarifications within that scope can be merged.
* New features and substantial redesigns move to a later cycle.

### Hard freeze

At hard freeze, **1 month** before release, the specification changes only for critical fixes:

* A critical fix addresses a critical security vulnerability or a defect in correctness or interoperability that blocks the release.
* Each fix follows the [critical fix procedure](#critical-fixes).
* More than half of the [Core Maintainers](/community/sep-guidelines#review-and-acceptance) must approve each fix in a recorded vote.

## SEP review and inclusion

Sponsorship, submission, and finalization follow the [SEP workflow](/community/sep-guidelines#workflow). A working group lead or Core Maintainer submits proposals to the [SEP review queue](https://voting.modelcontextprotocol.io/p/seps). The queue accepts submissions year-round. Submitting a proposal does not guarantee review time or inclusion in a release.

### SEP review queue

Release managers maintain the SEP review queue. Each entry records:

* A link to the proposal
* The sponsoring group and its representative
* The sponsor, if one is assigned
* Whether the request is for formal review or pre-review
* The readiness date, roadmap alignment, and target review cycle

An entry for formal review links to the SEP pull request in the [specification repository](https://github.com/modelcontextprotocol/modelcontextprotocol). This includes [Extensions Track](/community/sep-guidelines#sep-types) SEPs, which are proposed in the specification repository and not in an extension repository. An entry for pre-review can link to an early proposal anywhere, such as a working group or extension repository. That proposal does not need a SEP number or the sponsoring group's approval yet.

A working group lead or Core Maintainer can request a pre-review to discuss a proposal's direction, dependencies, and major concerns before the proposal is complete. A pre-review gives authors feedback but does not approve the proposal or reserve a place in a release.

### Review scheduling

Formal reviews take place at regular Core Maintainer meetings during the review window. Release managers build each meeting agenda from the SEP review queue in this order:

1. Proposals that are ready for formal review come before pre-reviews.
2. Within each of those two groups, roadmap-aligned proposals come first.
3. Among proposals with the same roadmap alignment, the proposal with the oldest readiness date comes first.

Release managers record the reason for any exception to this order in the queue. A proposal that is deferred only because the agenda was full keeps its readiness date. A proposal that was returned for substantive revision receives a new readiness date when it is resubmitted.

### Formal review

![Formal SEP review: the agenda is published 2 weeks before the meeting, reviewers comment on the pull request during the week before the meeting, the proposal is presented at the meeting, and the acceptance vote stays open for 7 calendar days.](https://mintcdn.com/mcp/DlhTaFDK8kDED8OR/images/sep-review-timeline-light.svg?fit=max\&auto=format\&n=DlhTaFDK8kDED8OR\&q=85\&s=de19ca755b0e8ec0c6140dfd1037f4ab)

A formal review takes three weeks, from the published agenda to the end of the vote.

1. **2 weeks before the meeting:** Release managers select ready proposals with the Core Maintainers and publish the agenda and proposal links. They invite each proposal's authors and its working group lead or sponsoring Core Maintainer to the meeting.
2. **1 week before the meeting:** During this week, reviewers leave comments on the pull request. Authors and sponsors respond and identify the questions that need discussion.
3. **At the meeting:** The author, working group lead, or sponsoring Core Maintainer presents the proposal, the remaining questions, and any implementation feedback.
4. **After the presentation:** The sponsor opens the [acceptance vote](/community/sep-guidelines#review-and-acceptance), which remains open for **7 calendar days**.

### Inclusion in a release

A SEP reaches [Final status](/community/sep-guidelines#workflow) when its sponsor has verified all required artifacts, including the specification changes, reference implementation, and any required conformance tests. To be included in a release, a SEP must reach Final and have its pull request merged by the soft freeze date.

The release date does not move for unfinished proposals. SEPs that miss soft freeze are considered for later releases:

* Accepted SEPs keep their status unless a substantial redesign requires another review.
* Proposals awaiting a decision keep their status and return to the SEP review queue.

Inclusion in a later release depends on the proposal's readiness and that cycle's scope. Changes for future releases remain in proposal branches or pull requests until the current release is published.

A freeze applies to everything that is not yet merged when it starts. A SEP that was already accepted, or whose vote was still open at that point, has to follow the freeze like any other change.

The review window applies to all SEP types. Process and Informational SEPs take effect after acceptance and implementation, independently of specification publication. Extensions follow their [publication lifecycle](/extensions/overview#extension-lifecycle).

## SDK deadlines

SDK maintainers should begin implementation as soon as a SEP is accepted. They should report specification ambiguities to the author and sponsor while fixes can still be merged. SDK implementations are not required for a SEP to reach Final status.

[Tier 1 SDKs](/community/sdk-tiers) publish beta versions **1.5 months** before the release and stable versions before the specification is published. The beta gives client and server developers half a month to report issues before hard freeze.

These deadlines cover the features required by the tiering policy, not experimental features or extensions. SDKs in other tiers are encouraged to publish betas on the same schedule.

Beta release notes identify the target specification release, the available functionality, known gaps, and where to report feedback. SDK maintainers work with release managers to keep the public readiness summary up to date with SDK versions, conformance results, gaps, owners, and expected resolution dates.

Release managers escalate a missed beta or stable milestone to the Core Maintainers and the [SDK Working Group](/community/working-groups/sdk) and report it in the release guidance. SDK delays do not postpone the specification release or automatically change an SDK's tier.

## Critical fixes

After hard freeze, the primary release manager coordinates each critical fix through a regular pull request. A critical fix does not need a separate SEP, a sponsor, or a meeting presentation.

1. The primary release manager confirms that the change meets the [hard-freeze criteria](#hard-freeze). The pull request documents the defect, why the fix cannot wait for the next release, the smallest change that fixes the defect, and the effect on SDKs and release artifacts.
2. The primary release manager opens a recorded vote of all eligible Core Maintainers. The vote can take place outside the review window. The primary release manager can shorten the seven-day voting period, but must notify all eligible Core Maintainers of the deadline and the reason.
3. Maintainers of the affected implementations review the change, and the relevant regression and conformance checks are run. If the change alters observable protocol behavior, the conformance tests are updated.
4. After approval and validation, the pull request is merged. The primary release manager records the vote, decision, and validation results, notifies the affected SDK maintainers, and updates the readiness summary and release notes.

If a defect cannot be fixed safely before the release, the affected feature and the changes that depend on it can be removed from the release. Removal follows the same procedure and vote. The rest of the specification is released on schedule.

Security-sensitive details follow the [security disclosure process](/community/policies#reporting-a-vulnerability). The decision and validation record stays in a restricted channel during an embargo and is published when disclosure permits.