# SDK Tiers
Source: https://modelcontextprotocol.io/community/sdk-tiers

What each SDK tier requires, how conformance is measured, how an SDK moves between tiers, and the issue labels SDK repositories must use.

This page defines the three SDK tiers, what each requires, how an SDK moves between them, and the issue labels SDK repositories must use. The tiers were adopted by [SEP-1730](/seps/1730), a Specification Enhancement Proposal (SEP), and are changed by a Process SEP. The [SDK Working Group](/community/working-groups/sdk) operates them, and each SDK's current tier is shown on the [SDKs page](/docs/sdk).

## Tier requirements

Tier 1 SDKs are fully supported and implement every non-experimental feature, including optional capabilities such as sampling and elicitation. SDKs in Tier 2 are actively maintained and working toward full specification support, and those in Tier 3 are experimental, partially implemented, or specialized. Experimental features and protocol extensions (such as Tasks and MCP Apps) are not required for any tier.

| Requirement | Tier 1: Fully Supported | Tier 2: Commitment to Full Support | Tier 3: Experimental |
| - | - | - | - |
| **Conformance Tests** | 100% pass rate | 80% pass rate | No minimum |
| **New Protocol Features** | Before new spec version release, timeline agreed per release based on feature complexity | Within 6 months | No timeline commitment |
| **Issue Triage** | Within 2 business days | Within a month | No requirement |
| **Critical Bug Resolution** | Within 7 days | Within two weeks | No requirement |
| **Stable Release** | Required with clear versioning | At least one stable release | Not required |
| **Documentation** | Comprehensive with examples for all features | Basic documentation covering core features | No minimum |
| **Dependency Policy** | Published update policy | Published update policy | Not required |
| **Roadmap** | Published roadmap | Published plan toward Tier 1 or explanation for remaining Tier 2 | Not required |

**Issue Triage** means labeling an issue and determining whether it is valid, not resolving it.

**Critical Bug** means a `P0` issue as defined under [Priority labels](#priority-only-if-actionable).

**Stable Release** means a published version explicitly marked as production-ready, for example version `1.0.0` or higher without a pre-release identifier such as `-alpha`, `-beta`, or `-rc`.

**Clear Versioning** means following idiomatic versioning patterns with a documented breaking-change policy.

**Roadmap** means a published set of concrete steps and work items tracking implementation of the required specification components (non-experimental features and optional capabilities, as scoped under [Conformance testing](#conformance-testing)).

## Conformance testing

Conformance is measured with the [conformance test suite](https://github.com/modelcontextprotocol/conformance). Each official SDK runs the suite against its default branch and publishes the results.

The pass rates in the matrix are calculated against applicable required tests only:

* Tests for the specification version the SDK targets
* Excluding tests marked as pending or skipped
* Excluding tests for experimental features
* Excluding legacy backward-compatibility tests (unless the SDK claims legacy support)
* Excluding tests labeled `disputed` in the conformance repository, until the dispute is resolved

Sustained test failures are handled under [Tier relegation](#tier-relegation).

## Tier advancement

To request a higher tier, an SDK's maintainers:

1. Self-assess the SDK against the [tier requirements](#tier-requirements).
2. Open an issue in the [modelcontextprotocol/modelcontextprotocol](https://github.com/modelcontextprotocol/modelcontextprotocol) repository with the supporting evidence.
3. Pass the conformance threshold for the requested tier on the latest stable release.
4. Obtain approval from the SDK Working Group.

The SDK Working Group makes the final tier assignment and records the decision and rationale as set out in its [charter](/community/working-groups/sdk).

## Tier relegation

An SDK may be moved to a lower tier if existing conformance tests on its latest stable release fail continuously for 4 weeks:

* **Tier 1 to Tier 2**: any conformance test fails.
* **Tier 2 to Tier 3**: more than 20% of conformance tests fail.

An SDK may also be relegated if issues remain unaddressed for two months.

The SDK Working Group may likewise relegate a Tier 1 SDK that consistently fails to surface specification deprecations as required by [Tier 1 SDK Obligations](/community/feature-lifecycle#tier-1-sdk-obligations). The group decides each relegation and records it with its rationale.

## Issue triage labels

SDK repositories must use the labels below. Two tier metrics are computed from them: triage response time (issue creation to first label) and critical bug resolution time (`P0` label to close).

### Type (pick one)

| Label | Description |
| - | - |
| `bug` | Something isn't working |
| `enhancement` | Request for new feature |
| `question` | Further information requested |

Repositories using [GitHub's native issue types](https://docs.github.com/en/issues/tracking-your-work-with-issues/using-issues/managing-issue-types-in-an-organization) satisfy this requirement without type labels.

### Status (pick one)

Use these exact label names in every repository.

| Label | Description |
| - | - |
| `needs confirmation` | Unclear if still relevant |
| `needs repro` | Insufficient information to reproduce |
| `ready for work` | Has enough information to start |
| `good first issue` | Good for newcomers |
| `help wanted` | Contributions welcome from those familiar with codebase |

### Priority (only if actionable)

| Label | Description |
| - | - |
| `P0` | Critical: core functionality failures or high-severity security |
| `P1` | Significant bug affecting many users |
| `P2` | Moderate issues, valuable feature requests |
| `P3` | Nice to haves, rare edge cases |

A `P0` issue is either:

* A security vulnerability with a CVSS score of 7.0 or higher (High or Critical severity)
* A core functionality failure that prevents basic MCP operations: connection establishment, message exchange, or use of the core primitives (tools, resources, prompts)