# SEP Guidelines
Source: https://modelcontextprotocol.io/community/sep-guidelines

When a Specification Enhancement Proposal is required and the procedure a proposal follows from pull request to Final.

A Specification Enhancement Proposal (SEP) is a design document that specifies a feature or process and explains its rationale. Its author is responsible for building consensus and recording dissenting opinions.

Changes to the SEP process require a Process SEP.

## When you need a SEP

Write a SEP for:

* A new, changed or removed protocol feature or method (a new RPC method such as `tools/execute`, a new capability negotiation field, a change to a transport)
* Any change that is not backward compatible
* A change to message formats or schema structure
* An interoperability convention supported outside the core specification
* A governance or process change
* Anything controversial or with several plausible designs, such as a change to how authorization works

Bug fixes, clarifications, editorial changes, new examples for existing features, schema fixes that do not change behavior, and tests go in an ordinary pull request. Amendments to the governance document itself follow the [amendment procedure](/community/governance#amendments), not this process. If unsure, ask in [Discord](/community/communication#discord) first.

## SEP types

* Standards Track: a new protocol feature or implementation, or an interoperability standard supported outside the core specification.
* Informational: a design issue or guidance for the community, with no new feature.
* Process: a process surrounding MCP, or a change to one.
* Extensions Track: a protocol extension. It receives the same review and acceptance as Standards Track. An accepted Extensions Track SEP moves the extension to Beta, and a second one moves it to Stable (see [Extension Lifecycle](/extensions/overview#extension-lifecycle) for the stages).

## Before you write

A SEP needs sponsorship from a working group or the Core Maintainer group before formal review (see [Sponsors](#sponsors)). Most proposals start with a working group.

To get a working group's sponsorship:

1. Check whether the idea fits the current focus on the [roadmap](/development/roadmap). SEPs outside its priority areas face a longer queue and a higher bar (see [SEP Prioritization](/development/roadmap#sep-prioritization)).
2. Bring the idea to the working group that covers the area, in its Discord channel or at a meeting (see [Joining a group](/community/working-interest-groups#joining-a-group)). An interest group can help frame the problem first, and a working group sponsors the SEP.
3. Reach [consensus](/community/working-interest-groups#making-decisions) in the working group, then draft a SEP that the group wants to [sponsor](#sponsors). Read the [design principles](/community/design-principles), try the idea as an [extension](/extensions/overview) first where its shape allows, and build a prototype that meets the [Prototype Requirements](#prototype-requirements).
4. The working group brings the SEP to the Core Maintainers for review through the [Workflow](#workflow).

If an interest group covers the area and no working group does, the interest group can start a working group for the idea through the [forming a group](/community/working-interest-groups#forming-a-group) process, and that working group sponsors the SEP. This is the normal path for areas an interest group owns. If no working or interest group covers the area, propose a new working group through the [forming a group](/community/working-interest-groups#forming-a-group) process. A thread in `#general` on Discord can help find people to join a new working group.

## Workflow

```mermaid theme={null}
flowchart TD
    Idea["Idea"]
    DraftPR["Draft pull request<br/>(not yet in the SEP process)"]
    Draft["draft status<br/>(pull request ready for review)"]
    Dormant["dormant"]
    Withdrawn["withdrawn"]
    InReview["in-review"]
    Decision{"Core Maintainers decide"}
    Accepted["accepted"]
    Rejected["rejected"]
    Final["final"]
    Superseded["superseded"]

    Idea -->|"Developed in the open,<br/>no sponsor yet"| DraftPR
    Idea -->|"Working group or Core Maintainers<br/>agree to sponsor"| Draft
    DraftPR -->|"Working group or Core Maintainers<br/>agree to sponsor"| Draft
    DraftPR -->|"180 days without a sponsor"| Dormant
    Dormant -->|"Sponsor found, PR reopened"| Draft
    Draft --> Withdrawn
    Draft -->|"Sponsor sets in-review"| InReview
    InReview --> Decision
    Decision --> Accepted
    Decision --> Rejected
    Decision -->|"Returned with feedback"| Draft
    Accepted -->|"Specification text, reference implementation<br/>and conformance test complete"| Final
    Final -->|"Replaced by a newer SEP"| Superseded
```

1. Copy [`seps/TEMPLATE.md`](https://github.com/modelcontextprotocol/modelcontextprotocol/blob/main/seps/TEMPLATE.md) to `seps/0000-<slug>.md` and fill it in.
2. Open a pull request against the [specification repository](https://github.com/modelcontextprotocol/modelcontextprotocol), titled `sep: <description>` as in `sep: propose task cancellation`, following the [pull request title guidelines](https://github.com/modelcontextprotocol/modelcontextprotocol/blob/main/CONTRIBUTING.md#pull-request-titles). Authors who are not members of the `modelcontextprotocol` GitHub organization ask the working group's leads or the [sponsor](#sponsors) to open the pull request and name them as the author.
3. The SEP number is the PR number. Rename the file (PR #1850 becomes `seps/1850-<slug>.md`), update the header, and run `npm run generate:seps`, or the `check:seps` CI job fails. Rename the pull request to `sep(SEP-1850): <description>`. A follow-up commit is enough, with no amend or force-push. Later pull requests about this SEP keep `SEP-1850` as their scope and link to it in the description.
4. Until a working group or the Core Maintainers agree to sponsor the SEP, it stays a draft pull request. A draft pull request is for developing a proposal in the open. It is not yet in the SEP process, the `Status` header in the SEP stays unset, and the `wg-support-needed` label marks it.
5. Once a group has agreed to [sponsor](#sponsors) the SEP, the pull request is marked ready for review. The `Sponsor` header names the person who acts on the sponsoring group's behalf, and that person sets `draft`. Review takes place in PR comments.
6. When the SEP is ready, the sponsor verifies that the sponsorship decision and prior discussion are linked in the pull request description, then sets `in-review`. The WG Lead or sponsoring Core Maintainer submits it to the [SEP review queue](https://voting.modelcontextprotocol.io/p/seps). Release managers schedule reviews during the [release cycle's review window](/community/release-cycle#milestones). The author and sponsor may present the proposal.
7. Core Maintainers decide under [Review and acceptance](#review-and-acceptance). The sponsor records the outcome, `accepted` or `rejected`, on the PR and in the SEP header.
8. For an accepted SEP, the author adds to the same PR: the specification prose, the `schema.ts` changes with regenerated output (see [CONTRIBUTING.md](https://github.com/modelcontextprotocol/modelcontextprotocol/blob/main/CONTRIBUTING.md#schema-changes)), a changelog entry, and any required documentation edits (for a deprecation, the four edits under [Deprecating a Feature](/community/feature-lifecycle#deprecating-a-feature)). The reference implementation is completed where it lives: an SDK branch, a fork or a standalone repository (see [Prototype Requirements](#prototype-requirements)). For a Standards Track SEP with observable protocol behavior, the conformance scenario and `sep-NNNN.yaml` are merged (see [Conformance Test Requirement](#conformance-test-requirement)). SDK implementations are not required for Final.
9. The sponsor verifies these artifacts and sets `final`. The PR is then merged.

The eight `Status` values, also defined on the [SEP index](/seps):

| Status | Meaning | Set by |
| - | - | - |
| `draft` | Has a sponsor, pull request ready for review, under informal review in PR comments | Sponsor |
| `in-review` | In the SEP review queue or on the Core Maintainer agenda for formal review | Sponsor |
| `accepted` | Approved, awaiting specification text, reference implementation and conformance | Sponsor, after the Core Maintainer decision |
| `rejected` | Declined by Core Maintainers | Sponsor, after the Core Maintainer decision |
| `withdrawn` | Withdrawn by the author | Author or sponsor |
| `final` | All artifacts complete and the PR merged | Sponsor |
| `superseded` | Replaced by a newer SEP | Sponsor |
| `dormant` | No sponsor after 180 days, PR closed, may be revived | Core Maintainers |

A SEP that has no sponsor after 180 days is marked `dormant` and its PR is closed. Dormant is not rejected: a dormant SEP is revived by finding a sponsor and reopening the PR, which returns it to `draft`.

## Sponsors

A working group sponsors a SEP. The Core Maintainers can also sponsor one. Both paths lead to the same review and the same acceptance requirements.

* Working group sponsorship: the working group whose scope the SEP falls in approves it through its [decision-making process](/community/working-interest-groups#making-decisions). [Before you write](#before-you-write) covers how a working group comes to sponsor a SEP.
* Core Maintainer sponsorship: the Core Maintainers agree to sponsor the SEP and designate a Core Maintainer to represent them. No separate working group approval is required, and the designated Core Maintainer consults the relevant working groups. Note that this path is the exception. In general Core Maintainers will not sponsor SEPs. The usual case is a proposal that comes from the Core Maintainers directly.

The `Sponsor` header names the Maintainer or Core Maintainer who acts on the sponsoring group's behalf, as in `Name (@handle), on behalf of the Transports Working Group` or `Name (@handle), on behalf of the Core Maintainers`. A qualified WG Lead may fill this role for a working group. For the Core Maintainers, the designated Core Maintainer does. The rest of this page calls this person the sponsor.

The sponsor is responsible for the SEP's status and labels and for tracking its implementation. The sponsor reviews the proposal and requests changes, presents it with the author, brings it to the Core Maintainers for review, verifies the Final artifacts, and makes every status change in the [Workflow](#workflow). That covers the `Status` field in the SEP file, which is canonical, and the matching PR label, which is for filtering. A sponsor without write access to the branch sets the field through the author. Authors do not edit `Status` or labels themselves. They ask their sponsor.

The sponsoring group, the sponsor and the author are responsible for moving the SEP forward. When the author cannot open pull requests on the repository, one of the working group's leads or the sponsor opens the pull request and names the author. The SEP is numbered from that pull request as usual.

A WG Lead may also triage and close in-scope SEPs under [Leadership](/community/working-interest-groups#leadership), subject to appeal to Core Maintainers.

## Prototype Requirements

A SEP needs a working prototype before it can be accepted: an implementation in an official SDK as a branch or fork, a standalone proof of concept of the key mechanics, integration tests that exercise the proposed behavior, or a reference server or client. The prototype should show that the core functionality works as described and that the API design is practical and ergonomic, surface edge cases and implementation problems, and be runnable by reviewers from included setup instructions. Pseudocode alone, or a design document without code, is not sufficient. Production quality is not required.

## Review and acceptance

Core Maintainers review `in-review` SEPs during the [release cycle's review window](/community/release-cycle#milestones), from **6 months** before release until the soft freeze date. Release managers publish the agenda and proposal links **2 weeks** before each meeting. Review considers the working prototype, benefit to the MCP ecosystem, community support and consensus, and fit with the [roadmap](/development/roadmap) and [design principles](/community/design-principles).

Release managers [order the SEP review queue](/community/release-cycle#review-scheduling) by roadmap alignment and then by the date each proposal became ready for review.

After the presentation, the sponsor opens a recorded seven-calendar-day vote and links the record from the SEP PR. Acceptance requires more than half of the Core Maintainers to vote in favor. The vote stays open for all seven days and must conclude before the soft freeze date.

The sponsor records the tally, decision, rationale, and follow-up on the PR and in the SEP review queue. If more than half of the Core Maintainers vote against a SEP, it is marked `rejected` and does not move forward in its current form. The author can revise the proposal based on the feedback and resubmit it for review. A proposal that reaches neither threshold returns to `draft` for revision or later review.

All current Core Maintainers, including Lead Maintainers, are eligible to vote. Emeritus members are not. The voting record lists the eligible voters and the revision being voted on. Abstentions and absences do not count as votes in favor, and a majority of the maintainers attending a meeting is not sufficient on its own.

If the proposal changes materially during the vote, it returns to review, and votes cast for the earlier revision do not carry over. A vote that cannot conclude before the review window closes is deferred to the next window.

Lead Maintainers keep their [existing authority](/community/governance#roles). A proposal that amends governance also has to meet the stricter requirements of the [governance amendment procedure](/community/governance#amendments).

## Conformance Test Requirement

A Standards Track SEP that introduces or modifies observable protocol behavior cannot reach `final` until the [conformance repository](https://github.com/modelcontextprotocol/conformance) has:

* A scenario tagged with the SEP number, targeting the repository's draft spec-version tag.
* A traceability file, `sep-NNNN.yaml`, mapping every MUST, MUST NOT, SHOULD and SHOULD NOT in the SEP's Specification section to a check ID or to a documented exclusion, with a tracking issue where the exclusion is a framework gap.
* The scenario passing against the SEP's reference implementation.

Process SEPs, Informational SEPs, and Standards Track SEPs with no observable protocol behavior (documentation clarifications, schema annotations that do not change validation, implementation-hardening recommendations) are exempt.

Anyone may write the scenario: the SEP author, an SDK maintainer, or any other contributor. The sponsor confirms that it exists and that `sep-NNNN.yaml` covers every normative statement, and the conformance repository's maintainers review the scenario PR for technical correctness. Writing the scenario before Core Maintainer review is encouraged, not required. [SEP-2484](/seps/2484) defines the traceability format and the dispute process.

## After the decision

A rejected SEP may be revised against the recorded feedback and resubmitted, or answered with a competing SEP.

Before Final, raise problems on the SEP's PR. A Final SEP is a frozen record of the design as accepted. Where the specification has since diverged, the specification governs: report problems as issues against it, not as edits to the SEP.

A SEP is withdrawn at the author's request. The author or the sponsor sets `withdrawn`. A SEP that replaces an earlier one carries a `Supersedes:` line in its header, and the earlier SEP is set `superseded`.

Ownership of a SEP may pass to a new author when the original author no longer has time for it or cannot be reached. The original author stays on as co-author if they wish. Disagreement with the author's direction is not grounds for transfer. Write a competing SEP instead.

## Template and tooling

SEP files live in [`seps/`](https://github.com/modelcontextprotocol/modelcontextprotocol/tree/main/seps), and each file's git history is the record of the proposal. [`seps/TEMPLATE.md`](https://github.com/modelcontextprotocol/modelcontextprotocol/blob/main/seps/TEMPLATE.md) gives the structure: a preamble, then Abstract, Motivation, Specification, Rationale, Backward Compatibility, Security Implications and Reference Implementation. The Abstract is about 200 words. Insufficient Motivation is by itself grounds for rejection. The Specification must be detailed enough for independent, interoperable implementations. In the Rationale, record the alternatives considered, the objections raised and the evidence of consensus. Backward Compatibility is mandatory whenever the SEP introduces an incompatibility, and states its severity and the migration path. Security Implications are stated explicitly, including when there are none.

`npm run generate:seps` renders the files into `docs/seps/`, and `npm run check:seps` verifies that the rendered pages are current. For a worked example, see [SEP-2567](/seps/2567), a recent Final Standards Track SEP.