# Working Groups and Interest Groups
Source: https://modelcontextprotocol.io/community/working-interest-groups

The MCP project's working groups and interest groups, how to join or start one, and the operating rules every group follows.

This page lists the project's working groups and interest groups, explains how to join or start one, and sets the operating rules every group follows. The rules were adopted by [SEP-2149](/seps/2149), a Specification Enhancement Proposal (SEP). A group's charter cannot override them, and changing them requires a Process SEP. Group membership is not required to take part in a group's work, though a [SEP](/community/sep-guidelines) needs [prior discussion](/community/sep-guidelines#before-you-write) with the relevant working group and its agreement to sponsor before the pull request is [marked ready for review](/community/sep-guidelines#workflow). You may take part in as many groups as your time allows.

## Working groups and interest groups

| | Working group | Interest group |
| - | - | - |
| Purpose | Build a concrete solution | Identify and discuss a problem |
| Output | SEPs, reference implementations, or stewardship of an endorsed project such as the Inspector, the Registry or an SDK | Problem statements, use cases, recommendations, and input to working groups and SEPs |
| Decisions | Binding within scope: lazy consensus, then vote, then escalation | Non-binding, by rough consensus |
| Led by | Leads | Facilitators |
| Duration | Until its deliverables are complete | Ongoing while the topic is relevant |
| Example | [Transports](/community/working-groups/transports) | [Security](/community/interest-groups/security) |

In the usual path an interest group frames a problem, and a working group solves it. That can be an existing working group or a new one the interest group starts through the [forming a group](#forming-a-group) process, and the working group sponsors any resulting SEP.

## Current groups

Working groups:

* [MCP Apps](/community/working-groups/apps)
* [Core Primitives](/community/working-groups/core-primitives)
* [File Uploads](/community/working-groups/file-uploads)
* [Filesystems](/community/working-groups/filesystems)
* [Governance](/community/working-groups/governance)
* [Infrastructure](/community/working-groups/infrastructure)
* [Inspector V2](/community/working-groups/inspector-v2)
* [Interceptors](/community/working-groups/interceptors)
* [Progressive Disclosure](/community/working-groups/progressive-disclosure)
* [Registry](/community/working-groups/registry)
* [SDK](/community/working-groups/sdk)
* [Server Card](/community/working-groups/server-card)
* [Skills Over MCP](/community/working-groups/skills-over-mcp)
* [Tasks and Events](/community/working-groups/tasks-events)
* [Transports](/community/working-groups/transports)

Interest groups:

* [Agents](/community/interest-groups/agents)
* [Authorization](/community/interest-groups/auth)
* [Enterprise](/community/interest-groups/enterprise)
* [Financial Services](/community/interest-groups/financial-services)
* [Scientific Computing](/community/interest-groups/scientific-computing)
* [Security](/community/interest-groups/security)
* [Tool Annotations](/community/interest-groups/tool-annotations)

## Joining a group

Join the group's Discord channel, which the charter names ([Communication](/community/communication#discord) gives the naming convention). Attend the group's call, listed on [meet.modelcontextprotocol.io](https://meet.modelcontextprotocol.io), and follow its agenda and notes thread (see [Meetings and channels](#meetings-and-channels)). Offering to take notes, prepare an agenda or facilitate a call is the fastest way in. Share your use cases in SEP discussions and take on working group deliverables when you are ready.

To be listed as a Participant, ask a Lead. WG Member status follows the nomination process under [Participation levels](#participation-levels). Member lists live in the [access repository](https://github.com/modelcontextprotocol/access), which drives GitHub team membership and Discord roles. The [Antitrust Policy](/community/antitrust) applies in every group meeting.

## Leadership

Each group has one or more Leads, called Facilitators in an interest group. A Lead or Facilitator must hold at least [Member](/community/contributor-ladder#member) status and show sustained engagement with the group's scope. They must be able to facilitate across organizations, represent several perspectives fairly, and commit to running the group's operations; for a WG Lead that means 2 to 3 hours a week. The group and its leadership must be sponsored by at least two Core Maintainers or one Lead Maintainer.

Every Lead and Facilitator must:

* schedule and run regular meetings under [Meetings and channels](#meetings-and-channels)
* set agendas with participants and publish them in advance
* make sure meeting notes are published
* keep the charter and other group documentation current
* keep the member list and access list in the [access repository](https://github.com/modelcontextprotocol/access) current
* recruit and retain a broad membership across organizations and perspectives

A WG Lead must also:

* drive the group's proposals through the [SEP process](/community/sep-guidelines) to resolution
* triage SEPs in the group's scope and close those that do not fit the roadmap, giving written rationale on the pull request; the author may appeal to Core Maintainers
* escalate blocked decisions to Core Maintainers with clear context
* keep the group's roadmap (the charter's Active Work Items) current and feed it into the [project roadmap](/development/roadmap)
* regularly check the group's general direction with one or more Core Maintainers
* post the quarterly update under [Reporting](#reporting)

Leading a group does not require Maintainer status, and it counts toward advancement to [Maintainer](/community/contributor-ladder#maintainer). A Lead or Facilitator who is not a Maintainer works with one for merge decisions. Lead authority covers group operations, not specification approval. A WG Lead may [sponsor SEPs](/community/sep-guidelines#sponsors) within the group's scope.

## Participation levels

| Level | Description | Privileges |
| - | - | - |
| Observer | Anyone interested in following the group's work | Read access, may attend meetings, limited discussion participation |
| Participant | Active contributor to group discussions | Can propose agenda items, participate in async votes |
| WG Member | Sustained contributor with demonstrated expertise | Counted for quorum (WGs only) |
| Lead/Facilitator | Operational leadership of the group | Sets agenda, facilitates, escalates |

WG Member is a group-level tier distinct from the project-wide [Member](/community/contributor-ladder#member) role: a person may be a WG Member without holding Member status, and the reverse. Interest groups primarily operate with Observers, Participants and Facilitators, and may adopt the WG Member tier if their work warrants formal decision-making.

In a working group, or an interest group that has adopted the tier, becoming a WG Member requires three things: sustained participation over 3 months with contributions of code, specification text, reviews or documentation; nomination by an existing WG Member or Lead; and no objection from the Leads, Core Maintainers or Lead Maintainers within 7 days. WG Members keep their name, organization and Discord handle current in the group's member list. A WG Member who does not participate for 3 consecutive months is moved to emeritus status and may return by demonstrating renewed participation.

## Making decisions

Working groups make binding decisions within their scope through three steps, each attempted before the next.

1. Lazy consensus. A proposal is announced with a clear deadline of at least 5 days for minor items and 10 days for significant items. Silence is consent. Any WG Member may block with a documented objection, which must propose alternatives or clear criteria for resolution. If no block is raised by the deadline, the proposal is accepted.
2. Formal vote. A vote is triggered when a WG Member blocks during the lazy consensus period, or when a Lead or three or more WG Members request one. Quorum is 50% of active WG Members. Routine matters pass by simple majority and scope changes by a two-thirds majority. Core Maintainer feedback is advisory unless explicitly stated as binding. Every vote is documented with rationale.
3. Escalation. If the vote fails to resolve the matter (no quorum, no passage, or a contested result), the Lead escalates to Core Maintainers under [Escalation](#escalation).

Interest groups operate by rough consensus and their output is non-binding. An interest group that has adopted the WG Member tier may use these steps for internal decisions.

Each working group's charter records, in its Authority and Decision Rights table, the decisions the group takes at each level. That table is approved with the charter and changed under [Amending or retiring a group](#amending-or-retiring-a-group).

## Escalation

The generic escalation procedure and response-time matrix are defined in the [Contributor Ladder](/community/contributor-ladder#escalation).

Technical and design disagreements within a group's scope are resolved in the group before Core Maintainers are involved: a working group uses [Making decisions](#making-decisions), and an interest group's Facilitator seeks rough consensus. Scope disputes (whether a topic falls within the charter), authority disputes (whether the group may decide a matter), cross-group conflicts, Code of Conduct or behavioral concerns, and membership or participation disputes should be escalated directly to Core Maintainers.

When a Lead escalates, the Core Maintainer group designates one of its members, who should not share organizational affiliation with the parties involved, to resolve the issue and report back to the group. That Core Maintainer provides binding guidance, requests more information, or recommends that the full Core Maintainer group deliberate. An escalation should receive an initial response within 5 business days.

## Meetings and channels

Leads set each group's meeting frequency, format and duration; there is no fixed cadence. Every group meeting must:

* be open to all community participants, with no closed or organization-internal meetings
* be published on [meet.modelcontextprotocol.io](https://meet.modelcontextprotocol.io) at least 7 days in advance
* have a public agenda; the agenda or a link to it should be posted as a [GitHub Discussion in the Meeting Notes category](https://github.com/modelcontextprotocol/modelcontextprotocol/discussions/) before the meeting
* have its notes published to the same discussion within 48 hours
* use the official Google Meet transcription as its only automated record; third-party AI notetakers and meeting bots are not permitted, per the [Code of Conduct](https://github.com/modelcontextprotocol/modelcontextprotocol/blob/main/CODE_OF_CONDUCT.md#community-meetings)
* run under the [Code of Conduct](/community/policies#code-of-conduct) and the [Antitrust Policy](/community/antitrust), whose Conduct of Meetings section requires agendas and minutes
* link [Project Policies](/community/policies) from its agenda

Leads should involve WG Members and Participants in preparing agendas, taking notes and facilitating.

Each group has a Discord channel (naming at [Communication](/community/communication#discord)) for quick questions and coordination; responses there are best effort. Long-form technical discussion goes to [GitHub Discussions](https://github.com/modelcontextprotocol/modelcontextprotocol/discussions/), which are triaged weekly, and a group may have its own Discussions category on request. Leads are granted the roles needed to manage and moderate both.

## Reporting

Each working group posts a quarterly update at the end of January, April, July and October as a document in its GitHub Discussions category, covering progress against deliverables, blocked items and escalations, membership changes, upcoming priorities, and resource needs. Core Maintainers may take it up at their meeting. Interest groups have no reporting requirement but should keep their charter and member list current.

## Forming a group

### Working group

A working group is formed when a widely acknowledged problem needs coordinated work. Prior discussion in an interest group helps but is not required. With a clear deliverable you may propose a working group directly. The group and its Leads need the sponsorship set out under [Leadership](#leadership); ask in the Discord channel closest to the topic or in `#wg-ig-group-creation`. Once sponsored, the proposers submit a charter as described in [Submitting a charter](/community/charter-template#submitting-a-charter). The WG Lead approves the initial member list.

### Interest group

Fill out the creation template in the `#wg-ig-group-creation` channel on [Discord](https://discord.gg/modelcontextprotocol). A Core Maintainer reviews the proposal, and the group and its Facilitators need the same sponsorship. Once sponsored, the Facilitators organize the group and submit a charter the same way, with the file under `docs/community/interest-groups/`.

## Amending or retiring a group

A change to a group's charter is proposed by a Lead, a Facilitator or a Core Maintainer, approved by Core Maintainers, and recorded in the charter's Changelog.

A working group is retired when its Lead or a Core Maintainer proposes retirement with rationale and a Core Maintainer or Lead Maintainer approves. It is also retired when it has completed all planned deliverables or has had no active work for a sustained period. Core Maintainers or Lead Maintainers may retire an interest group that is no longer active or needed.

In both cases the group's documentation is archived and its channels are marked inactive.